---
title: Claude Academy enrollment fields and rules
url: https://platform.claude.com/docs/en/manage-claude/academy-enrollments/fields-and-rules
description: What each field of an enrollment holds, which enrollments the Admin API lists, what a request can set, and how to fix errors.
---

This page lists the fields, rules, and errors that apply when you [read Claude Academy enrollments with the Admin API](https://platform.claude.com/docs/en/manage-claude/academy-enrollments).

## Enrollment fields

This is an enrollment in a course that the member hasn’t completed:

```json Enrollment
{
  "type": "academy_enrollment",
  "id": "acen_01JABCDEFGHXYZ",
  "actor": {
    "type": "user_actor",
    "user_id": "user_01J3K4L5M6N7P8",
    "email_address": "sam@example.com"
  },
  "course_id": "acco_tk9do23ky8ac",
  "course_title": "Claude Code 101",
  "status": {
    "type": "in_progress"
  },
  "created_at": "2026-10-03T16:20:00Z",
  "updated_at": "2026-10-04T09:12:30.500000Z",
  "badge_issued_at": null
}
```

An enrollment has these fields. Times are in UTC.

| Field | Description |
| ----- | ----- |
| `type` | `academy_enrollment` |
| `id` | The enrollment’s ID. A member has at most one enrollment in each course. |
| `actor.type` | `user_actor`, for a member. Anthropic can add types. |
| `actor.user_id` | For `user_actor` only: the member’s user ID, which [List members](https://platform.claude.com/docs/en/manage-claude/user-management#list-members) also returns |
| `actor.email_address` | For `user_actor` only: the member’s verified email address, or `null` if they have none |
| `course_id` | The course’s ID |
| `course_title` | The course’s title in English, or `null` if the course isn’t offered to your organization |
| `status.type` | How far the member got. See [Enrollment statuses](https://platform.claude.com/docs/en/manage-claude/academy-enrollments/fields-and-rules#statuses). |
| `status.completed_at` | When the member completed the course, or `null` if the date isn’t known. Only a `completed` status has this field. |
| `created_at` | When the member first enrolled. An enrollment that came from Skilljar, the former course site, has the date from there. |
| `updated_at` | When Claude Academy recorded the enrollment, when its status or badge last changed, or when the member [moved it to your organization](https://platform.claude.com/docs/en/manage-claude/academy-enrollments/fields-and-rules#listed-enrollments), whichever is latest |
| `badge_issued_at` | When the member got the course’s badge, or `null` if they don’t have it |

Enrollments don’t include scores, quiz attempts, time spent, or progress through a course’s lessons. Don’t use `updated_at` (csharp, go: `UpdatedAt`; java: `updatedAt()`; php: `updatedAt`) to measure activity, because it doesn’t change as a member goes through lessons unless the status does.

## Enrollment statuses

These are the statuses. Anthropic can add others, so treat one that your code doesn’t recognize as not completed:

| `status.type` | The member |
| ----- | ----- |
| `enrolled` | Enrolled, and hasn’t started a lesson or taken a quiz on Claude Academy |
| `in_progress` | Started a lesson or took a quiz |
| `completed` | Completed the course. This status is final. |
| `withdrawn` | Withdrew from the course |

## Request parameters

`GET /v1/organizations/academy/enrollments` takes these parameters. All are optional.

| Parameter | Description |
| ----- | ----- |
| `order_by` | `created_at` (the default) or `updated_at` |
| `order` | `desc` (the default) or `asc` |
| `limit` | How many enrollments a page holds, from 1 to 1,000. The default is 20. |
| `page` | The `next_page` of the previous response. Send it with the same filters and order. On the last page, `next_page` is `null`. |
| `updated_at[gte]`, `updated_at[gt]` | A time to read from. These can also return enrollments that last changed slightly before it. |
| `updated_at[lte]`, `updated_at[lt]` | A time to read to |

The `updated_at` filters need `order_by=updated_at` and a time with a time zone, such as `2026-10-08T18:04:10Z`.

## Listed enrollments

The Admin API lists current members’ enrollments that count toward your organization. Whichever of these came first determines where an enrollment counts:

* **The member enrolled in the course on Claude Academy:** It counts toward the organization or personal account that they were signed in to then.
* **The member [brought the course over from Skilljar](https://academy.claude.com/help/faq#skilljar-progress):** It counts toward the organization or personal account that they were signed in to when they first brought courses over. If any of those courses counts toward your organization, courses that arrive from Skilljar later can too.

An enrollment that a member [moves from a personal account to your organization](https://academy.claude.com/help/faq#move-course-to-organization) counts toward your organization. An enrollment is deleted when the member deletes their Claude Academy data or their Claude account.

## Errors

Errors follow the format in [Claude API errors](https://platform.claude.com/docs/en/api/errors). These need a solution that’s particular to enrollments:

| Error | Cause | Solution |
| ----- | ----- | ----- |
| 400 `this endpoint is not supported for this organization type` | The key’s organization isn’t a Claude Enterprise organization. | Use a key from a Claude Enterprise organization. |
| 401 | The key isn’t an Enterprise Admin API key, it was disabled or deleted, or only part of it was sent. | Send the whole of an active Enterprise Admin API key. A Console Admin API key or a Developer API key doesn’t work. |
| 403 `Missing required scopes. Got: {scopes} Needed: {scopes}` | The key lacks the `read:academy` scope. | [Create a key](https://platform.claude.com/docs/en/manage-claude/academy-enrollments#before-you-begin) with that scope. |
| 404 | The key is for a [parent organization](https://platform.claude.com/docs/en/manage-claude/enterprise-admin-api-key-scopes#which-organizations-a-key-reaches). | Use a key created in claude.ai in the organization whose enrollments you want. |
| 404 | Your organization has HIPAA readiness enabled. | None. The endpoint isn’t available to your organization. |
| 429 | Your organization sent too many requests. This endpoint has a limit of its own besides the [Admin API’s rate limit](https://platform.claude.com/docs/en/manage-claude/user-management#rate-limits). | Wait the number of seconds in the `retry-after` header and try again. Send one request at a time. |

The two 404 errors are the same, so check both causes.